# Text-to-SQL with Claude

Learn how to generate complex SQL queries from natural language using prompting techniques, self-improvement, and RAG.

## Contents

- `guide.ipynb`: Main tutorial notebook
- `data/`: Data files for examples and testing
- `evaluation/`: Evaluation scripts using Promptfoo

For evaluation instructions, see `evaluation/README.md`.
